# bufo

The frog. Bufo started life as a custom emoji set (the "bufo pack")
that spread through tech-company workspaces in the late 2010s and never
left. He has a reaction face for every situation and is, by all accounts,
just trying his best.

These GIFs are from the community **bufo** emoji set at
[bufo.zone](https://bufo.zone) and are not covered by this repository's
MIT license — see the top-level `LICENSE` file.

This is one example of a character pack — fifteen GIFs and a manifest
mapping them to the seven states. The idle state has nine variants so the
home screen rotates through different blinks and glances instead of looping
one clip.

Drag this folder onto the Hardware Buddy window to install, or
`python3 tools/flash_character.py characters/bufo` to flash over USB.
